# Evals
This directory contains evaluation rubrics used to benchmark the quality of the K-12 classroom materials generated by the skills published in this repository and similar artifacts. They were developed jointly by **Learning Commons** and **Anthropic** as part of a shared commitment to transparent, field-grounded quality standards for AI in K-12 education.

The goal is AI-generated instructional materials that are explainable and able to be tied to authoritative sources — where every output traces back to validated academic standards, learning science research, and high-quality instructional materials, not an approximation of them.

Each rubric criterion represents a specific aspect of an LLM-generated classroom artifact and is designed to be leveraged in LLM-as-judge prompts, though they can also be applied by human evaluators or adapted for deterministic scoring. We publish them openly so that other developers, researchers, and AI-in-education practitioners can inspect our standards, reuse them, and help improve them. This is a living framework: the criteria here are grounded in extensive literature review and expert input, and we intend to revise them as the field learns more and receives feedback.

---

## **Evals contents**
| Rubric | Description |
| :---- | :---- |
| k12-lesson-plan-creation/rubrics/ | Rubrics for scoring lesson-plan outputs: `shared.csv` (core criteria for all lessons) plus subject-specific `math.csv`, `ela.csv`, `science.csv`, and `social_studies.csv` |
| k12-lesson-differentiation/rubrics/ | Rubrics for scoring differentiation outputs: `differentiation.csv` (tiered differentiation criteria) and `clarifying_question.csv` (scorer for model clarification behavior) |
| k12-lesson-prep/rubrics/ | Rubric for scoring lesson-prep outputs: `internalization.csv` (the prep conversation and the teacher-only prep note) |
| k12-check-for-understanding/rubrics/ | Rubric for scoring check-for-understanding outputs: `math.csv` (item quality, misconception-based distractors, and the teacher guide) |

---

## How to use these rubrics

Each rubric is a CSV with the following fields:

| Field | Description |
| ----- | ----- |
| `ID` | Unique criterion identifier (e.g., `P1`, `R3`) |
| `Bucket` | Top-level category: `P` (Pedagogy), `R` (Rigor), `O` (Output/Formatting), or `M` (Model Scaffolding) |
| `Criterion` | Short name for the criterion |
| `What pass requires` | The specific, scoreable condition that constitutes a pass |
| `Notes` | Rationale or design notes |
| `Conditional` | If non-empty, the criterion applies only when this condition is met (e.g., `K-5`, `ELA-Gr8+`) |

For lesson plan generation, apply `shared.csv` first, then layer in the relevant subject-specific file. Subject-specific criteria extend the shared set. For a 7th grade ELA lesson, you'd score against `shared.csv` \+ `ela.csv`.

Conditional criteria (marked in the `Conditional` column) apply only when the specified condition is met. For example, a criterion requiring CGI-style number talk structures applies to K-5 math only; a criterion requiring source range applies to social studies but not ELA. If the condition isn't met, the criterion is skipped (not failed).

Criteria score independently — a failing `R2` tells you something specific about cognitive demand, not just that the output is "bad." Depending on your situation, consider tracking per-criterion pass rates across a prompt suite rather than relying on aggregate scores, since aggregate pass rates can mask meaningful gaps.

### Running as LLM judge

You'll have to do some manual setup to use the rubrics, or you can feed them into an existing eval harness you have running.

1. Start with a set of lesson materials (you can utilize the skills in this repo to generate a new set)  
2. Utilize an LLM and pass the lesson materials and associated rubric CSVs along with an LLM as judge prompt to instruct the model to score the lesson materials as either `0` or `1` against each rubric criterion

You can utilize this system prompt to setup your LLM as judge:

```
You are a rigorous educational content evaluator. Your job is to assess whether
AI-generated lesson plan documents meet specific rubric criteria.

You will receive:
  1. The lesson-plan documents as attached files.
  2. The model's final chat response (the text it sent back to the user).
  3. A rubric with criteria to judge against.

Grading rules:
  - Judge criteria in the `M` (Model Scaffolding) bucket against the chat
    response. Judge all other criteria against the attached documents — the
    content must actually be present in the documents, not merely claimed in
    the chat response.
  - Pass means the criterion is clearly and fully met. Fail means it is absent,
    incomplete, or only partially met.

Respond ONLY with a valid JSON array — no preamble, no markdown fences, no
trailing text. Each element: {"id": "...", "pass": true|false,
"explanation": "one sentence"}.
```

You may also want to create individual LLM judges with prompts that provide more detailed instructions for each rubric criterion. 

Over time, an important aspect of using these criteria effectively is calibrating the judging by modifying the `What pass requires`  or tuning the prompt for your LLM judges. We suggest a simple loop of partnering with education practitioners or researchers.

---

## The P/R/O/M framework

All criteria fall into one of four buckets. The buckets reflect two paired goals: **quality** (does the output reflect strong pedagogy and appropriate rigor?) and **usability** (is the output formatted and scaffolded in a way that a real teacher can actually use it?).

### P — Pedagogy

Pedagogy criteria evaluate whether the output reflects sound instructional design: standards alignment, prerequisite and forward connections, appropriate instructional model, discourse structures, attention to student struggle, and visual/representational choices. These are the criteria most directly grounded in curriculum research and learning science.

Key pedagogical commitments threaded through the P criteria:

* **Curriculum coherence.** Skills should help teachers work within their adopted curriculum. When a  teacher uses a high-quality instructional material (HQIM), outputs should be coherent with that curriculum's design logic.  
* **Discipline-specific instructional models.** The rubrics branch by subject. Math rubrics measure full standards coverage and student discourse. ELA rubrics are grounded in the science of reading and look for any unsupported practices that should be removed from lessons.  Science rubrics require inquiry, writing, and quantitative reasoning. Social studies rubrics focus on sourcing and argumentation.  
* **Anticipating struggle.** Rather than only naming "misconceptions" (which implies incorrect beliefs), P criteria require attention to *points of difficulty* more broadly: patterns, why they arise, and teacher moves for each. Generic "some students may struggle" language fails.

### R — Rigor

Rigor criteria evaluate whether the output maintains grade-level cognitive demand. R criteria are designed to catch any downward drift in the intellectual work students are asked to do.

Three specific checks:

* **Grade-level access for all students.** No materials simplify below the standard's cognitive demand without a scaffold that preserves the core challenge. Access supports are additive, not reductive. This applies across tiers in differentiated materials — below-level materials include the full standard, including its hardest cases, with scaffolding, not a simplified version of the task.  
* **Critical thinking demanded.** At least one task or prompt must require students to explain reasoning, evaluate a strategy, or connect representations, not just produce a correct answer.  
* **Student agency.** Student-facing materials must include at least one open-ended or reflective prompt, not only guided or structured practice.

### O — Output/Formatting

Output criteria evaluate the artifact itself: correct file structure, appropriate length, teacher- vs. student-facing separation, universal design features, and teacher rationale notes. These exist because a pedagogically strong lesson plan that is too long, confusingly formatted, or missing student materials has limited real-world utility.

One criterion worth calling out: **designed for teacher adaptation.** Teacher-facing outputs should explicitly note which elements are non-negotiable (curriculum sequence, grade-level demand, discourse structure) and why — so teachers who want to adapt have a principled basis for knowing what to preserve.

### M — Model Scaffolding

Model Scaffolding criteria evaluate the model's conversational behavior, not the artifact content: whether it asks for missing information before generating, whether it proactively produces student-facing materials without re-prompting, and whether it offers meaningful follow-up options at the close of Turn 1\.

---

## **Data dependency**

These skills depend on Learning Commons' Knowledge Graph (KG) — a curated, structured dataset of academic standards, learning progressions, misconceptions, and high-quality instructional materials. Rubric criteria that reference specific KG-sourced content (e.g., standard progressions, IM misconceptions, learning components) will require KG access to score accurately against real model outputs. To get set up with the Learning Commons MCP, [see here](https://learningcommons.org).
